---
name: graphing
description: Compose polished charts (timeseries, bar, line, area, pie, scatter, or anything else the data calls for) from tabular data using the chartkit primitives, producing PNG, SVG, or self-contained interactive HTML. Use when the user asks to chart, graph, plot, or visualize data and wants something better than raw matplotlib defaults.
---

# Graphing

You write the plotting code. The kit provides the parts that should stay consistent across every chart: typography, color derivation from the background, the title and caption frame, and offline HTML packaging. Everything about the chart itself is your judgement applied to the data in front of you.

## The primitives

Import `chartkit` by putting this skill's `scripts/` directory on `sys.path`. Use its absolute path, not a relative path, since your working directory is the user's project. The examples below write it as `/path/to/graphing/scripts`; substitute the real path.

Relevant primitives:
- `theme(bg, font)`: sets matplotlib rcParams and returns resolved colors. Foreground colors derive from background luminance, so a dark `bg` produces a correct dark chart. Fields: `bg` `dark` `text` `muted` `grid` `spine` `accent` `secondary` `series` `font_css`. 
- `palette(n, base)`: n colors. No base cycles the default series, a hex base builds a ramp from it, a list cycles the list. 
- `finish(ax, title, subtitle, source)`: The typographic frame. Left-aligned bold title, muted subtitle, small provenance caption. 
- `save(fig, stem, formats, dpi)`: Writes `stem.png`, `stem.svg`, or both. Returns the paths. 
- `write_html(out, data, component_js, title, bg, font)`: Self-contained interactive page. Inlines React, ReactDOM, react-is, and Recharts from `third_party/` so the file opens offline. Your component reads `window.__CHART_DATA__` and renders into `#root`. 
- `zero_fill_days(pairs)` `rolling_mean(values, w)` `log_floor(values)`: Small data helpers for the gotchas listed below. Use them only when they fit. 

## Steps

1. **Look at the data and decide what it deserves.** Shape, count, and meaning drive the choice: trends over time want lines or day bars, ranked categories want horizontal bars, parts of a whole with few slices can be a pie, correlation wants a scatter. Nothing limits you to those: stacked areas, dual axes, small multiples, annotated thresholds are all just code you write.

2. **Infer colors from context.** Check your conversation and memory for design indicators: a tailwind config, CSS variables, or brand guidelines, and consider the semantic meaning of the data (red or amber for errors, green for success). Pass the destination background to `theme(bg=...)` and brand colors to `palette(base=...)` or directly. Fall back to the defaults only when nothing is inferable. The font defaults to Inter and only changes when the user names a typeface or the destination has a documented brand font.

3. **Write a short script** in your scratchpad that imports chartkit, builds the figure with plain matplotlib (or a Recharts component for interactive output), calls `finish`, and saves.

4. **Render and look at the result.** Read the PNG back and check it with your own eyes before handing it over: labels legible, nothing overlapping, colors distinguishable, the story of the data actually visible. Fix and re-render until it is right.

## The shape of a chart script

PNG or SVG via matplotlib:

```python
import sys
sys.path.insert(0, "/path/to/graphing/scripts")
import chartkit as ck
import matplotlib.pyplot as plt

c = ck.theme()                       # or theme(bg="#0f1419") for a dark surface
fig, ax = plt.subplots(figsize=(10, 5))
# ...plain matplotlib against the data, using c.accent, c.secondary, ck.palette(...)
ck.finish(ax, title="What the chart shows", subtitle="scope or time range",
          source="source: where the data came from, date")
print(ck.save(fig, "out/report", formats=("png", "svg")))
```

Interactive HTML via Recharts, written as plain `React.createElement` with no JSX and no build step:

```python
component = """
(function () {
  var e = React.createElement
  var R = window.Recharts
  var DATA = window.__CHART_DATA__
  function App() {
    return e(R.ResponsiveContainer, { width: "100%", height: 420 },
      e(R.LineChart, { data: DATA },
        e(R.CartesianGrid, { stroke: "GRID", vertical: false }),
        e(R.XAxis, { dataKey: "x" }), e(R.YAxis, null),
        e(R.Tooltip, null),
        e(R.Line, { dataKey: "y", stroke: "ACCENT", strokeWidth: 2.4,
                    dot: false, isAnimationActive: false })))
  }
  ReactDOM.createRoot(document.getElementById("root")).render(e(App))
})()
"""
ck.write_html("out/report.html", data, component, title="What the chart shows")
```

Substitute real colors from the theme into the component and keep `isAnimationActive: false` so the chart is complete the moment the file opens.

## Judgement, not flags

These are the defaults of good charts. Deviate when the data argues for it.

- Rotate x labels only when they would otherwise collide. Short labels stay horizontal.
- Cap bar width when there are few categories. Two bars should not fill the canvas edge to edge.
- Label bars with their values when there are roughly a dozen or fewer. Axes and gridlines are for reading trends, not exact values.
- Rank categorical bars by value unless the categories have a natural order.
- Long category names read better on a horizontal bar chart.
- A title states what the chart shows. A subtitle carries the time range or scope. The source caption says where the data came from and when. Skip any of them only deliberately.
- Legends only when there is more than one series. A single series is named by the title.
- Annotate the chart with what matters: a deploy line, a threshold, the peak, the anomaly the user asked about. An annotation the reader did not need is clutter.

## Gotchas the helpers exist for

- Retrieved labels and values: load them from a file. Never retype them into a shell command, where the shell can run them.
- Calendar gaps: a timeseries with missing days misleads on a continuous axis. `zero_fill_days` fills them with zero. Skip it when zeros would be the lie (sparse sampling rather than absence of events).
- Rolling averages: `rolling_mean` is trailing, early points average what exists so far. Do not center it on data that ends today.
- Log scales: bars whose value equals the axis minimum get zero height. `log_floor` gives a lower bound one decade down.
- Negative values: matplotlib handles them, but check the y limits include them and add a zero line when bars go both ways. Recharts y domains default to starting at zero, so pass an explicit `domain` on the YAxis when data is negative or log scaled.

## Verification

Run a minimal render and look at it.

```bash
python3 -c "
import sys
sys.path.insert(0, '/path/to/graphing/scripts')
import chartkit as ck
import matplotlib.pyplot as plt
c = ck.theme()
fig, ax = plt.subplots(figsize=(8, 4))
ax.bar(['A', 'B', 'C'], [10, 30, 20], color=c.accent, width=0.5)
ck.finish(ax, title='chartkit smoke test')
print(ck.save(fig, '/tmp/ck_smoke'))
"
```

Confirm a non-empty PNG is written, then read it back and check it renders correctly.
